# Authorization Server Discovery
Source: https://modelcontextprotocol.io/specification/2026-07-28/basic/authorization/authorization-server-discovery

This document describes the mechanisms by which MCP servers advertise their associated
authorization servers to MCP clients, as well as the discovery process through which MCP
clients can determine authorization server endpoints and supported capabilities.

## Authorization Server Location

MCP servers **MUST** implement the OAuth 2.0 Protected Resource Metadata ([RFC9728](https://datatracker.ietf.org/doc/html/rfc9728))
specification to indicate the locations of authorization servers. The Protected Resource Metadata document returned by the MCP server **MUST** include
the `authorization_servers` field containing at least one authorization server.

The specific use of `authorization_servers` is beyond the scope of this specification; implementers should consult
OAuth 2.0 Protected Resource Metadata ([RFC9728](https://datatracker.ietf.org/doc/html/rfc9728)) for
guidance on implementation details.

Implementors should note that Protected Resource Metadata documents
can define multiple authorization servers. The responsibility for
selecting which authorization server to use lies with the MCP client,
following the guidelines specified in
[RFC9728 Section 7.6 "Authorization Servers"](https://datatracker.ietf.org/doc/html/rfc9728#name-authorization-servers).

When multiple authorization servers are listed in `authorization_servers`, each is an
independent OAuth 2.0 authorization server. Consistent with
[RFC 6749 Section 2.2](https://datatracker.ietf.org/doc/html/rfc6749#section-2.2), client
identifiers are unique to the authorization server that issued them. Clients **MUST** maintain
separate registration state (client credentials, tokens) per authorization server and
**MUST NOT** assume that credentials valid for one authorization server will be accepted by
another. See
[Authorization Server Binding](/specification/2026-07-28/basic/authorization/client-registration#authorization-server-binding)
for the requirements on associating client credentials with the authorization server that issued them.

## Protected Resource Metadata Discovery Requirements

MCP servers **MUST** implement one of the following discovery mechanisms to provide authorization server location information to MCP clients:

1. **WWW-Authenticate Header**: Include the resource metadata URL in the `WWW-Authenticate` HTTP header under `resource_metadata` when returning `401 Unauthorized` responses, as described in [RFC9728 Section 5.1](https://datatracker.ietf.org/doc/html/rfc9728#name-www-authenticate-response).

2. **Well-Known URI**: Serve metadata at a well-known URI as specified in [RFC9728](https://datatracker.ietf.org/doc/html/rfc9728). This can be either:
   * At the path of the server's MCP endpoint: `https://example.com/public/mcp` could host metadata at `https://example.com/.well-known/oauth-protected-resource/public/mcp`
   * At the root: `https://example.com/.well-known/oauth-protected-resource`

MCP clients **MUST** support both discovery mechanisms and use the resource metadata URL from the parsed `WWW-Authenticate` headers when present; otherwise, they **MUST** fall back to constructing and requesting the well-known URIs in the order listed above.

MCP clients **MUST** be able to parse `WWW-Authenticate` headers and respond appropriately to `HTTP 401 Unauthorized` responses from the MCP server.

Servers can also include a `scope` parameter in the `WWW-Authenticate` challenge to indicate the
scopes required for accessing the resource; the scope semantics and the associated client behavior
are defined in the [Scope Selection Strategy](/specification/2026-07-28/basic/authorization#scope-selection-strategy) section.

## Authorization Server Metadata Discovery

MCP uses the default `oauth-authorization-server` well-known URI
suffix defined in
[RFC 8414 Section 3.1](https://datatracker.ietf.org/doc/html/rfc8414#section-3.1)
for authorization server metadata discovery. MCP does not define
an application-specific well-known URI suffix.

To handle different issuer URL formats and ensure
interoperability with both OAuth 2.0 Authorization Server
Metadata and OpenID Connect Discovery 1.0 specifications, MCP
clients **MUST** attempt multiple well-known endpoints when
discovering authorization server metadata.

The discovery approach is based on
[RFC 8414 Section 3.1 "Authorization Server Metadata Request"](https://datatracker.ietf.org/doc/html/rfc8414#section-3.1)
for OAuth 2.0 Authorization Server Metadata discovery and
[RFC 8414 Section 5 "Compatibility Notes"](https://datatracker.ietf.org/doc/html/rfc8414#section-5)
for OpenID Connect Discovery 1.0 interoperability.

For issuer URLs with path components
(e.g., `https://auth.example.com/tenant1`), clients **MUST**
try endpoints in the following priority order:

1. OAuth 2.0 Authorization Server Metadata with path insertion:
   `https://auth.example.com/.well-known/oauth-authorization-server/tenant1`
2. OpenID Connect Discovery 1.0 with path insertion:
   `https://auth.example.com/.well-known/openid-configuration/tenant1`
3. OpenID Connect Discovery 1.0 path appending:
   `https://auth.example.com/tenant1/.well-known/openid-configuration`

For issuer URLs without path components
(e.g., `https://auth.example.com`), clients **MUST** try:

1. OAuth 2.0 Authorization Server Metadata:
   `https://auth.example.com/.well-known/oauth-authorization-server`
2. OpenID Connect Discovery 1.0:
   `https://auth.example.com/.well-known/openid-configuration`

After retrieving a metadata document, MCP clients **MUST** validate it as required by [RFC8414 Section 3.3](https://datatracker.ietf.org/doc/html/rfc8414#section-3.3) or [OpenID Connect Discovery Section 4.3](https://openid.net/specs/openid-connect-discovery-1_0.html#ProviderConfigurationValidation): the `issuer` value in the document **MUST** be identical to the issuer identifier used to construct the well-known URL. If they differ, the client **MUST NOT** use the metadata. For example, a document fetched from `https://attacker.example/.well-known/oauth-authorization-server` that contains `"issuer": "https://honest.example"` **MUST** be rejected.

## Sequence Diagram

The following diagram outlines an example flow:

```mermaid theme={null}
sequenceDiagram
    participant C as Client
    participant M as MCP Server (Resource Server)
    participant A as Authorization Server

    Note over C: Attempt unauthenticated MCP request
    C->>M: MCP request without token
    M-->>C: HTTP 401 Unauthorized (may include WWW-Authenticate header)

    alt Header includes resource_metadata
        Note over C: Extract resource_metadata URL from header
        C->>M: GET resource_metadata URI
        M-->>C: Resource metadata with authorization server URL
    else No resource_metadata in header
        Note over C: Fallback to well-known URI probing
        Note over M: _Not applicable if the MCP server is at the root_
        C->>M: GET /.well-known/oauth-protected-resource/mcp
        alt Sub-path metadata found
            M-->>C: Resource metadata with authorization server URL
        else Sub-path not found
            C->>M: GET /.well-known/oauth-protected-resource
            alt Root metadata found
                M-->>C: Resource metadata with authorization server URL
            else Root metadata not found
                Note over C: Abort or use pre-configured values
            end
        end
    end

    Note over C: Validate RS metadata,<br />build AS metadata URL

    C->>A: GET Authorization server metadata endpoint
    Note over C,A: Try OAuth 2.0 and OpenID Connect<br/>discovery endpoints in priority order
    A-->>C: Authorization server metadata

    Note over C,A: OAuth 2.1 authorization flow happens here

    C->>A: Token request
    A-->>C: Access token

    C->>M: MCP request with access token
    M-->>C: MCP response
    Note over C,M: MCP communication continues with valid token
```