# Client Registration
Source: https://modelcontextprotocol.io/specification/2026-07-28/basic/authorization/client-registration

MCP supports three client registration mechanisms. Choose based on your scenario:

* **[Client ID Metadata Documents](#client-id-metadata-documents)**: When client and server have no prior relationship (most common)
* **[Pre-registration](#pre-registration)**: When client and server have an existing relationship
* **[Dynamic Client Registration](#dynamic-client-registration)**: For backwards compatibility or specific requirements

Clients supporting all options **SHOULD** use the following priority order:

1. Use pre-registered client information for the server if the client has it available
2. Use Client ID Metadata Documents if the Authorization Server indicates that it supports them (via `client_id_metadata_document_supported` in OAuth Authorization Server Metadata)
3. Use Dynamic Client Registration as a fallback if the Authorization Server supports it (via `registration_endpoint` in OAuth Authorization Server Metadata)
4. Prompt the user to enter the client information if no other option is available

## Client ID Metadata Documents

MCP clients and authorization servers **SHOULD** support OAuth Client ID Metadata Documents as specified in
[OAuth Client ID Metadata Document](https://datatracker.ietf.org/doc/html/draft-ietf-oauth-client-id-metadata-document-00)
for client registration.

This approach enables clients to use HTTPS URLs as client identifiers, where the URL points to a JSON document
containing client metadata. This addresses the common MCP scenario where servers and clients have
no pre-existing relationship.

### Implementation Requirements

MCP implementations supporting Client ID Metadata Documents **MUST** follow the requirements specified in
[OAuth Client ID Metadata Document](https://datatracker.ietf.org/doc/html/draft-ietf-oauth-client-id-metadata-document-00).
Key requirements include:

**For MCP Clients:**

* Clients **MUST** host their metadata document at an HTTPS URL following RFC requirements
* The `client_id` URL **MUST** use the "https" scheme and contain a path component, e.g. `https://example.com/client.json`
* The metadata document **MUST** include at least the following properties: `client_id`, `client_name`, `redirect_uris`
* Clients **MUST** ensure the `client_id` value in the metadata matches the document URL exactly
* Clients **MAY** use `private_key_jwt` for client authentication (e.g., for requests to the token endpoint) with appropriate JWKS configuration as described in [Section 6.2 of Client ID Metadata Document](https://www.ietf.org/archive/id/draft-ietf-oauth-client-id-metadata-document-00.html#section-6.2)

**For Authorization Servers:**

* **SHOULD** fetch metadata documents when encountering URL-formatted client_ids
* **MUST** validate that the fetched document's `client_id` matches the URL exactly
* **SHOULD** cache metadata respecting HTTP cache headers
* **MUST** validate redirect URIs presented in an authorization request against those in the metadata document
* **MUST** validate the document structure is valid JSON and contains required fields
* **SHOULD** follow the security considerations in [Section 6 of Client ID Metadata Document](https://www.ietf.org/archive/id/draft-ietf-oauth-client-id-metadata-document-00.html#section-6) and in [Client ID Metadata Document Security](/specification/2026-07-28/basic/authorization/security-considerations#client-id-metadata-document-security)

### Example Metadata Document

```json theme={null}
{
  "client_id": "https://app.example.com/oauth/client-metadata.json",
  "client_name": "Example MCP Client",
  "client_uri": "https://app.example.com",
  "logo_uri": "https://app.example.com/logo.png",
  "redirect_uris": [
    "http://127.0.0.1:3000/callback",
    "http://localhost:3000/callback"
  ],
  "application_type": "native",
  "grant_types": ["authorization_code"],
  "response_types": ["code"],
  "token_endpoint_auth_method": "none"
}
```

### Client ID Metadata Documents Flow

The following diagram illustrates the complete flow when using Client ID Metadata Documents:

```mermaid theme={null}
sequenceDiagram
    participant User
    participant Client as MCP Client
    participant Server as Authorization Server
    participant Metadata as Metadata Endpoint<br/>(Client's HTTPS URL)
    participant Resource as MCP Server

    Note over Client,Metadata: Client hosts metadata at<br/>https://app.example.com/oauth/client-metadata.json

    User->>Client: Initiates connection to MCP Server
    Client->>Server: Authorization Request<br/>client_id=https://app.example.com/oauth/client-metadata.json<br/>redirect_uri=http://localhost:3000/callback

    Server->>User: Authentication prompt
    User->>Server: Provides credentials
    Note over Server: Authenticates user

    Note over Server: Detects URL-formatted client_id

    Server->>Metadata: GET https://app.example.com/oauth/client-metadata.json
    Metadata-->>Server: JSON Metadata Document<br/>{client_id, client_name, redirect_uris, ...}

    Note over Server: Validates:<br/>1. client_id matches URL<br/>2. redirect_uri in allowed list<br/>3. Document structure valid<br/>4. (Optional) Domain allowed via trust policy

    alt Validation Success
        Server->>User: Display consent page with client_name
        User->>Server: Approves access
        Server->>Client: Authorization code via redirect_uri
        Client->>Server: Exchange code for token<br/>client_id=https://app.example.com/oauth/client-metadata.json
        Server-->>Client: Access token
        Client->>Resource: MCP requests with access token
        Resource-->>Client: MCP responses
    else Validation Failure
        Server->>User: Error response<br/>error=invalid_client or invalid_request
    end

    Note over Server: Cache metadata for future requests<br/>(respecting HTTP cache headers)
```

### Advertising CIMD Support

Authorization servers advertise that they support clients using Client ID Metadata Documents by including the following property in their OAuth Authorization Server metadata:

```json theme={null}
{
  "client_id_metadata_document_supported": true
}
```

MCP clients **SHOULD** check for this capability and **MAY** fall back to
[Dynamic Client Registration](#dynamic-client-registration)
or [pre-registration](#pre-registration) if unavailable.

## Pre-registration

MCP clients **SHOULD** support an option for static client credentials such as those supplied by a pre-registration flow. This could be:

1. Hardcode a client ID (and, if applicable, client credentials) specifically for the MCP client to use when
   interacting with that authorization server, or
2. Present a UI to users that allows them to enter these details, after registering an
   OAuth client themselves (e.g., through a configuration interface hosted by the
   server).

## Dynamic Client Registration

> [!WARNING]
>
> **Deprecated**: Dynamic Client Registration is deprecated as of protocol
> version `2026-07-28` ([PR
> \#2858](https://github.com/modelcontextprotocol/modelcontextprotocol/pull/2858)).
> Under the [feature lifecycle policy](/community/feature-lifecycle), it remains
> in the specification for at least twelve months after that revision's release
> before it becomes eligible for removal. New implementations should use [Client
> ID Metadata Documents](#client-id-metadata-documents) instead. This option
> remains available for backwards compatibility with authorization servers that
> do not support Client ID Metadata Documents. See the [deprecated features
> registry](/specification/2026-07-28/deprecated).

MCP clients and authorization servers **MAY** support the
OAuth 2.0 Dynamic Client Registration Protocol [RFC7591](https://datatracker.ietf.org/doc/html/rfc7591)
to allow MCP clients to obtain OAuth client IDs without user interaction.
This option is included for backwards compatibility with earlier versions of the MCP authorization spec.

### Application Type and Redirect URI Constraints

When authorization servers support OpenID Connect (OIDC) and
Dynamic Client Registration, they may enforce additional
constraints on redirect URIs based on the `application_type`
parameter as defined in
[OpenID Connect Dynamic Client Registration 1.0](https://openid.net/specs/openid-connect-registration-1_0.html).

MCP clients **MUST** specify an appropriate `application_type`
during Dynamic Client Registration. Omitting it defaults to
`"web"` under OIDC, which can conflict with native-style redirect
URIs; non-OIDC servers safely ignore the parameter.

* **Native applications** (desktop applications, mobile apps,
  CLI tools, and locally-hosted web applications accessed via
  `localhost`) **SHOULD** use `application_type: "native"`
* **Web applications** (remote browser-based applications
  served from a non-local host) **SHOULD** use
  `application_type: "web"`

MCP clients **MUST** be prepared to handle registration
failures due to redirect URI constraints when authorization
servers implement OIDC. When a registration request is rejected,
clients **SHOULD** surface a meaningful error to the user or
developer. Clients **MAY** retry registration with an adjusted
`application_type` or with redirect URIs that conform to the
authorization server's requirements for the given application
type.

## Authorization Server Binding

Clients that use pre-registered credentials, or persist client credentials obtained via Dynamic Client
Registration, **MUST** associate those
credentials with the specific authorization server that issued them,
keyed by the authorization server's `issuer` identifier. When the
authorization server changes (detected via updated
[protected resource metadata](/specification/2026-07-28/basic/authorization/authorization-server-discovery#authorization-server-location)),
clients **MUST NOT** reuse client credentials
from a different authorization server and **MUST** re-register
with the new authorization server.

Pre-registered credentials are inherently specific to a particular
authorization server. If the authorization server indicated by
protected resource metadata no longer matches the one the
credentials were registered with, clients **SHOULD** surface an
error rather than silently attempting to use mismatched credentials.

Client IDs based on Client ID Metadata Documents are portable
across authorization servers, since they are self-hosted HTTPS URLs
resolved by the authorization server on demand. No re-registration
is needed when the authorization server changes.