# Authorization
Source: https://modelcontextprotocol.io/specification/2026-07-28/basic/authorization/index

## Introduction

### Purpose and Scope

The Model Context Protocol provides authorization capabilities at the transport level,
enabling MCP clients to make requests to restricted MCP servers on behalf of resource
owners. This specification defines the authorization flow for HTTP-based transports.

### Protocol Requirements

Authorization is **OPTIONAL** for MCP implementations. When supported:

* Implementations using an HTTP-based transport **SHOULD** conform to this specification.
* Implementations using an STDIO transport **SHOULD NOT** follow this specification, and
  instead retrieve credentials from the environment.
* Implementations using alternative transports **MUST** follow established security best
  practices for their protocol.

### Standards Compliance

This authorization mechanism is based on established specifications listed below, but
implements a selected subset of their features to ensure security and interoperability
while maintaining simplicity:

* OAuth 2.1 IETF DRAFT ([draft-ietf-oauth-v2-1-13](https://datatracker.ietf.org/doc/html/draft-ietf-oauth-v2-1-13))
* OAuth 2.0 Bearer Token Usage
  ([RFC6750](https://datatracker.ietf.org/doc/html/rfc6750))
* OAuth 2.0 Authorization Server Metadata
  ([RFC8414](https://datatracker.ietf.org/doc/html/rfc8414))
* OAuth 2.0 Dynamic Client Registration Protocol
  ([RFC7591](https://datatracker.ietf.org/doc/html/rfc7591))
* Resource Indicators for OAuth 2.0
  ([RFC8707](https://www.rfc-editor.org/rfc/rfc8707.html))
* OAuth 2.0 Protected Resource Metadata ([RFC9728](https://datatracker.ietf.org/doc/html/rfc9728))
* OAuth 2.0 Authorization Server Issuer Identification ([RFC9207](https://datatracker.ietf.org/doc/html/rfc9207))
* OAuth Client ID Metadata Documents ([draft-ietf-oauth-client-id-metadata-document-00](https://datatracker.ietf.org/doc/html/draft-ietf-oauth-client-id-metadata-document-00))
* [OpenID Connect Discovery 1.0](https://openid.net/specs/openid-connect-discovery-1_0.html)
* OpenID Connect Dynamic Client Registration 1.0 ([OpenID Connect Registration](https://openid.net/specs/openid-connect-registration-1_0.html))

## Roles

A protected *MCP server* acts as an [OAuth 2.1 resource server](https://www.ietf.org/archive/id/draft-ietf-oauth-v2-1-13.html#name-roles),
capable of accepting and responding to protected resource requests using access tokens.

An *MCP client* acts as an [OAuth 2.1 client](https://www.ietf.org/archive/id/draft-ietf-oauth-v2-1-13.html#name-roles),
making protected resource requests on behalf of a resource owner.

The *authorization server* is responsible for interacting with the user (if necessary) and issuing access tokens for use at the MCP server.
The implementation details of the authorization server are beyond the scope of this specification. It may be hosted with the
resource server or a separate entity. [Authorization Server Discovery](/specification/2026-07-28/basic/authorization/authorization-server-discovery)
specifies how an MCP server indicates the location of its corresponding authorization server to a client.

## Overview

1. Authorization servers **MUST** implement OAuth 2.1 with appropriate security
   measures for both confidential and public clients.

2. Authorization servers and MCP clients **SHOULD** support [OAuth Client ID Metadata Documents](/specification/2026-07-28/basic/authorization/client-registration#client-id-metadata-documents)
   ([draft-ietf-oauth-client-id-metadata-document-00](https://datatracker.ietf.org/doc/html/draft-ietf-oauth-client-id-metadata-document-00)).

3. Authorization servers and MCP clients **MAY** support the OAuth 2.0 Dynamic Client Registration
   Protocol ([RFC7591](https://datatracker.ietf.org/doc/html/rfc7591)). Note that
   [Dynamic Client Registration](/specification/2026-07-28/basic/authorization/client-registration#dynamic-client-registration)
   is deprecated and retained for backwards compatibility with authorization servers that do not support Client ID Metadata Documents.

4. MCP servers **MUST** implement OAuth 2.0 Protected Resource Metadata ([RFC9728](https://datatracker.ietf.org/doc/html/rfc9728)).
   MCP clients **MUST** use OAuth 2.0 Protected Resource Metadata for [authorization server discovery](/specification/2026-07-28/basic/authorization/authorization-server-discovery).

5. MCP authorization servers **MUST** provide at least one of the following discovery mechanisms:

   * OAuth 2.0 Authorization Server Metadata ([RFC8414](https://datatracker.ietf.org/doc/html/rfc8414))
   * [OpenID Connect Discovery 1.0](https://openid.net/specs/openid-connect-discovery-1_0.html)

   MCP clients **MUST** support both [discovery mechanisms](/specification/2026-07-28/basic/authorization/authorization-server-discovery#authorization-server-metadata-discovery) to obtain the information required to interact with the authorization server.

## Authorization Server Discovery

MCP servers advertise their associated authorization servers through OAuth 2.0 Protected
Resource Metadata, and MCP clients determine authorization server endpoints and supported
capabilities through authorization server metadata discovery. Implementations **MUST**
follow the normative discovery requirements defined in
[Authorization Server Discovery](/specification/2026-07-28/basic/authorization/authorization-server-discovery).

## Client Registration

Before initiating the authorization flow, MCP clients **MUST** obtain a client ID through
one of three registration mechanisms: Client ID Metadata Documents, pre-registration, or
Dynamic Client Registration, following the requirements and selection priority defined in
[Client Registration](/specification/2026-07-28/basic/authorization/client-registration).

## Scope Selection Strategy

MCP servers **SHOULD** include a `scope` parameter in the `WWW-Authenticate` header as defined in
[RFC 6750 Section 3](https://datatracker.ietf.org/doc/html/rfc6750#section-3)
to indicate the scopes required for accessing the resource. This provides clients with immediate
guidance on the appropriate scopes to request during authorization,
following the principle of least privilege and preventing clients from requesting excessive permissions.

The scopes included in the `WWW-Authenticate` challenge **MAY** match `scopes_supported`, be a subset
or superset of it, or an alternative collection that is neither a strict subset nor
superset. Clients **MUST NOT** assume any particular set relationship between the challenged
scope set and `scopes_supported`. Clients **MUST** treat the scopes provided in the
challenge as authoritative for the current operation. These scopes are required to
satisfy the current request. When re-authorizing, clients **SHOULD** include these scopes
alongside any previously granted scopes to avoid losing permissions needed for other operations
(see [Step-Up Authorization Flow](#step-up-authorization-flow)). Servers **SHOULD** strive for
consistency in how they construct scope sets but they are not required to surface every dynamically
issued scope through `scopes_supported`.

Example 401 response with scope guidance:

```http theme={null}
HTTP/1.1 401 Unauthorized
WWW-Authenticate: Bearer resource_metadata="https://mcp.example.com/.well-known/oauth-protected-resource",
                         scope="files:read"
```

When implementing authorization flows, MCP clients **SHOULD** follow the principle of least privilege by requesting
only the scopes necessary for their intended operations. During the initial authorization handshake, MCP clients
**SHOULD** follow this priority order for scope selection:

1. **Use `scope` parameter** from the initial `WWW-Authenticate` header in the 401 response, if provided
2. **If `scope` is not available**, use all scopes defined in `scopes_supported` from the Protected Resource Metadata document, omitting the `scope` parameter if `scopes_supported` is undefined.

The `scopes_supported` field is intended to represent the minimal set of scopes necessary
for basic functionality (see [Scope Minimization](/docs/2026-07-28/tutorials/security/security_best_practices#scope-minimization)),
with additional scopes requested incrementally through the step-up authorization flow steps
described in the [Scope Challenge Handling](#scope-challenge-handling) section.

## Authorization Flow Steps

The registration step shown in the flow uses one of the mechanisms defined in
[Client Registration](/specification/2026-07-28/basic/authorization/client-registration).

The complete Authorization flow proceeds as follows:

```mermaid theme={null}
sequenceDiagram
    participant B as User-Agent (Browser)
    participant C as Client
    participant M as MCP Server (Resource Server)
    participant A as Authorization Server

    C->>M: MCP request without token
    M->>C: HTTP 401 Unauthorized with WWW-Authenticate header
    Note over C: Extract resource_metadata URL from WWW-Authenticate

    C->>M: Request Protected Resource Metadata
    M->>C: Return metadata

    Note over C: Parse metadata and extract authorization server(s)<br/>Client determines AS to use

    C->>A: GET Authorization server metadata endpoint
    Note over C,A: Try OAuth 2.0 and OpenID Connect<br/>discovery endpoints in priority order
    A-->>C: Authorization server metadata

    alt Client ID Metadata Documents
        Note over C: Client uses HTTPS URL as client_id
        Note over A: Server detects URL-formatted client_id
        A->>C: Fetch metadata from client_id URL
        C-->>A: JSON metadata document
        Note over A: Validate metadata and redirect_uris
    else Dynamic client registration
        C->>A: POST /register
        A->>C: Client Credentials
    else Pre-registered client
        Note over C: Use existing client_id
    end

    Note over C: Generate PKCE parameters<br/>Include resource parameter<br/>Apply scope selection strategy<br/>Record expected issuer
    C->>B: Open browser with authorization URL + code_challenge + resource
    B->>A: Authorization request with resource parameter
    Note over A: User authorizes
    A->>B: Redirect to callback with authorization code + iss
    B->>C: Authorization code callback
    Note over C: Validate iss against recorded issuer (RFC 9207)
    C->>A: Token request + code_verifier + resource
    A->>C: Access token (+ refresh token)
    C->>M: MCP request with access token
    M-->>C: MCP response
    Note over C,M: MCP communication continues with valid token
```

### Authorization Response Validation

Before redirecting the user-agent, the client **MUST** record the `issuer` value from the selected authorization server's validated metadata document (see [Authorization Server Metadata Discovery](/specification/2026-07-28/basic/authorization/authorization-server-discovery#authorization-server-metadata-discovery)) and associate it with the same per-request record used to store the PKCE code verifier (and the `state` value, if used). The validation in this section depends on that recorded value being authentic; it provides no protection if the expected issuer was obtained from an unvalidated source.

MCP authorization servers **SHOULD** include the `iss` parameter in authorization responses, including error responses, as defined in [RFC9207 Section 2](https://datatracker.ietf.org/doc/html/rfc9207#section-2). Authorization servers that include the `iss` parameter **MUST** advertise this by setting `authorization_response_iss_parameter_supported` to `true` in their metadata ([RFC9207 Section 2.3](https://datatracker.ietf.org/doc/html/rfc9207#section-2.3)).

On receiving the authorization response, MCP clients **MUST** apply the validation in [RFC9207 Section 2.4](https://datatracker.ietf.org/doc/html/rfc9207#section-2.4) before transmitting the authorization code to any token endpoint:

| `authorization_response_iss_parameter_supported` | `iss` in response | Client action |
| - | - | - |
| `true` | present | Compare to the recorded issuer using simple string comparison ([RFC3986 Section 6.2.1][1]) |
| `true` | absent | Reject the response |
| `false` or absent | present | Compare to the recorded issuer using simple string comparison ([RFC3986 Section 6.2.1][1]) |
| `false` or absent | absent | Proceed |

[1]: https://datatracker.ietf.org/doc/html/rfc3986#section-6.2.1

The third row applies the local-policy provision in [RFC9207 Section 2.4](https://datatracker.ietf.org/doc/html/rfc9207#section-2.4): this specification compares a present `iss` against the recorded issuer regardless of metadata advertisement, to accommodate authorization servers that emit `iss` before updating their metadata.

A future revision of this specification is expected to upgrade authorization server inclusion of `iss` from **SHOULD** to **MUST**. Implementers are encouraged to emit and validate `iss` now to ease that transition; client rejection behavior on `iss` absence will continue to be keyed on `authorization_response_iss_parameter_supported` until that revision defines the upgrade path.

After decoding the `iss` value from the `application/x-www-form-urlencoded` response per [RFC 9207 Section 2.4](https://datatracker.ietf.org/doc/html/rfc9207#section-2.4), clients **MUST NOT** apply scheme or host case folding, default-port elision, trailing-slash, or percent-encoding normalization ([RFC 3986 Sections 6.2.2-6.2.3](https://datatracker.ietf.org/doc/html/rfc3986#section-6.2.2)) before comparison.

This validation applies equally to error responses - on mismatch the client **MUST NOT** act on or display `error`, `error_description`, or `error_uri`.

## Resource Parameter Implementation

MCP clients **MUST** implement Resource Indicators for OAuth 2.0 as defined in [RFC 8707](https://www.rfc-editor.org/rfc/rfc8707.html)
to explicitly specify the target resource for which the token is being requested. The `resource` parameter:

1. **MUST** be included in both authorization requests and token requests.
2. **MUST** identify the MCP server that the client intends to use the token with.
3. **MUST** use the canonical URI of the MCP server as defined in [RFC 8707 Section 2](https://www.rfc-editor.org/rfc/rfc8707.html#name-access-token-request).

### Canonical Server URI

For the purposes of this specification, the canonical URI of an MCP server is defined as the resource identifier as specified in
[RFC 8707 Section 2](https://www.rfc-editor.org/rfc/rfc8707.html#section-2) and aligns with the `resource` parameter in
[RFC 9728](https://datatracker.ietf.org/doc/html/rfc9728).

MCP clients **SHOULD** provide the most specific URI that they can for the MCP server they intend to access, following the guidance in [RFC 8707](https://www.rfc-editor.org/rfc/rfc8707). While the canonical form uses lowercase scheme and host components, implementations **SHOULD** accept uppercase scheme and host components for robustness and interoperability.

Examples of valid canonical URIs:

* `https://mcp.example.com/mcp`
* `https://mcp.example.com`
* `https://mcp.example.com:8443`
* `https://mcp.example.com/server/mcp` (when path component is necessary to identify individual MCP server)

Examples of invalid canonical URIs:

* `mcp.example.com` (missing scheme)
* `https://mcp.example.com#fragment` (contains fragment)

> **Note:** While both `https://mcp.example.com/` (with trailing slash) and `https://mcp.example.com` (without trailing slash) are technically valid absolute URIs according to [RFC 3986](https://www.rfc-editor.org/rfc/rfc3986), implementations **SHOULD** consistently use the form without the trailing slash for better interoperability unless the trailing slash is semantically significant for the specific resource.

For example, if accessing an MCP server at `https://mcp.example.com`, the authorization request would include:

```
&resource=https%3A%2F%2Fmcp.example.com
```

MCP clients **MUST** send this parameter regardless of whether authorization servers support it.

## Access Token Usage

### Token Requirements

Access token handling when making requests to MCP servers **MUST** conform to the requirements defined in
[OAuth 2.1 Section 5 "Resource Requests"](https://datatracker.ietf.org/doc/html/draft-ietf-oauth-v2-1-13#section-5).
Specifically:

1. MCP client **MUST** use the Authorization request header field defined in
   [OAuth 2.1 Section 5.1.1](https://datatracker.ietf.org/doc/html/draft-ietf-oauth-v2-1-13#section-5.1.1):

```
Authorization: Bearer <access-token>
```

Note that authorization **MUST** be included in every HTTP request from client to server.

2. Access tokens **MUST NOT** be included in the URI query string

Example request:

```http theme={null}
POST /mcp HTTP/1.1
Host: mcp.example.com
Authorization: Bearer eyJhbGciOiJIUzI1NiIs...
Content-Type: application/json
Accept: application/json, text/event-stream
MCP-Protocol-Version: 2026-07-28
Mcp-Method: tools/list

{
  "jsonrpc": "2.0",
  "id": 1,
  "method": "tools/list",
  "params": {
    "_meta": {
      "io.modelcontextprotocol/protocolVersion": "2026-07-28",
      "io.modelcontextprotocol/clientInfo": {
        "name": "ExampleClient",
        "version": "1.0.0"
      },
      "io.modelcontextprotocol/clientCapabilities": {}
    }
  }
}
```

### Token Handling

MCP servers, acting in their role as an OAuth 2.1 resource server, **MUST** validate access tokens as described in
[OAuth 2.1 Section 5.2](https://datatracker.ietf.org/doc/html/draft-ietf-oauth-v2-1-13#section-5.2).
MCP servers **MUST** validate that access tokens were issued specifically for them as the intended audience,
according to [RFC 8707 Section 2](https://www.rfc-editor.org/rfc/rfc8707.html#section-2).
If validation fails, servers **MUST** respond according to
[OAuth 2.1 Section 5.3](https://datatracker.ietf.org/doc/html/draft-ietf-oauth-v2-1-13#section-5.3)
error handling requirements. Invalid or expired tokens **MUST** receive an HTTP 401
response.

MCP clients **MUST NOT** send tokens to the MCP server other than ones issued by the MCP server's authorization server.

MCP servers **MUST** only accept tokens that are valid for use with their
own resources.

MCP servers **MUST NOT** accept or transit any other tokens.

## Refresh Tokens

This section provides guidance for MCP Clients and MCP Servers when handling or issuing
refresh tokens for both OAuth and OpenID Connect.

**MCP Clients** that desire refresh tokens:

* **MUST** keep refresh tokens confidential in transit and storage as specified in [OAuth 2.1 Section 4.3](https://datatracker.ietf.org/doc/html/draft-ietf-oauth-v2-1-13#section-4.3)
* **SHOULD** include `refresh_token` in their `grant_types` client metadata
* **MAY** add `offline_access` to the `scope` parameter of the authorization and token requests when the Authorization Server metadata contains it in `scopes_supported`
* **MUST NOT** assume refresh tokens will be issued; the AS retains discretion

**MCP Servers** (Protected Resources) **SHOULD NOT** include `offline_access` in
`WWW-Authenticate` scope or Protected Resource Metadata `scopes_supported`, as refresh
tokens are not a resource requirement.

## Error Handling

Servers **MUST** return appropriate HTTP status codes for authorization errors:

| Status Code | Description | Usage |
| - | - | - |
| 401 | Unauthorized | Authorization required or token invalid |
| 403 | Forbidden | Invalid scopes or insufficient permissions |
| 400 | Bad Request | Malformed authorization request |

### Scope Challenge Handling

This section covers handling insufficient scope errors during runtime operations when
a client already has a token but needs additional permissions. This follows the error
handling patterns defined in [OAuth 2.1 Section 5](https://datatracker.ietf.org/doc/html/draft-ietf-oauth-v2-1-13#section-5)
and leverages the metadata fields from [RFC 9728 (OAuth 2.0 Protected Resource Metadata)](https://datatracker.ietf.org/doc/html/rfc9728).

#### Runtime Insufficient Scope Errors

When a client makes a request with an access token with insufficient
scope during runtime operations, the server **SHOULD** respond with:

* `HTTP 403 Forbidden` status code (per [RFC 6750 Section 3.1](https://datatracker.ietf.org/doc/html/rfc6750#section-3.1))
* `WWW-Authenticate` header with the `Bearer` scheme and additional parameters:
  * `error="insufficient_scope"` - indicating the specific type of authorization failure
  * `scope="required_scope1 required_scope2"` - specifying the minimum scopes needed for the operation
  * `resource_metadata` - the URI of the Protected Resource Metadata document (for consistency with 401 responses)
  * `error_description` (optional) - human-readable description of the error

**Server Scope Management**: When responding with insufficient scope errors, servers
**SHOULD** include the scopes needed to satisfy the current operation in the `scope`
parameter, consistent with
[RFC 6750 Section 3.1](https://datatracker.ietf.org/doc/html/rfc6750#section-3.1).
The `scope` attribute describes the scopes necessary to access
the requested resource — servers are not required to include
the client's previously granted scopes.

Whatever scope-inclusion strategy a server adopts, servers **SHOULD** include all
scopes required for the current operation in a single challenge.
Challenging incrementally (returning one missing scope, then another
on the subsequent retry) forces multiple authorization round-trips
for a single operation and degrades user experience. The required
scopes may be determined dynamically based on the specific request
arguments and context, but once determined, they should be emitted
together.

Servers **SHOULD** be consistent in their scope inclusion strategy to provide predictable behavior for clients.

Servers **SHOULD** consider the user experience impact when determining which scopes to include in the
response, as misconfigured scopes may require frequent user interaction.

Scope accumulation across operations is a client-side responsibility. See the
[Step-Up Authorization Flow](#step-up-authorization-flow) for the scope-union requirement.

Example insufficient scope response:

```http theme={null}
HTTP/1.1 403 Forbidden
WWW-Authenticate: Bearer error="insufficient_scope",
                         scope="files:write",
                         resource_metadata="https://mcp.example.com/.well-known/oauth-protected-resource",
                         error_description="File write permission required for this operation"
```

#### Step-Up Authorization Flow

Clients will receive scope-related errors during initial authorization or at runtime (`insufficient_scope`).
Clients **SHOULD** respond to these errors by requesting a new access token with an increased set of scopes via a step-up authorization flow or handle the errors in other, appropriate ways.
Clients acting on behalf of a user **SHOULD** attempt the step-up authorization flow. Clients acting on their own behalf (`client_credentials` clients)
**MAY** attempt the step-up authorization flow or abort the request immediately.

The flow is as follows:

1. **Parse error information** from the authorization server response or `WWW-Authenticate` header
2. **Determine required scopes** by computing the union of the
   client's previously requested scope set and the scopes from
   the current challenge. This ensures previously granted
   permissions are preserved when servers emit per-operation
   scope challenges per
   [RFC 6750 Section 3.1](https://datatracker.ietf.org/doc/html/rfc6750#section-3.1).
   Clients **MAY** also consult the
   [Scope Selection Strategy](#scope-selection-strategy) for
   initial scope selection guidance.
3. **Initiate (re-)authorization** with the determined scope set
4. **Retry the original request** with the new authorization no more than a few times. If it still fails, treat this as a permanent authorization failure

Clients **SHOULD** implement retry limits and **SHOULD** track scope upgrade attempts to avoid
repeated failures for the same resource and operation combination.

Servers **MUST** account for scope hierarchies, where a broader scope implies narrower ones, when
deciding whether a token is sufficient for an operation.

## Security Considerations

Implementations of this specification **MUST** follow the normative security
requirements in [Security Considerations](/specification/2026-07-28/basic/authorization/security-considerations),
covering token audience binding and validation, token theft, communication security,
authorization code protection, mix-up and confused deputy attacks, open redirection,
and Client ID Metadata Document security.

## MCP Authorization Extensions

There are several authorization extensions to the core protocol that define additional authorization mechanisms. These extensions are:

* **Optional** - Implementations can choose to adopt these extensions
* **Additive** - Extensions do not modify or break core protocol functionality; they add new capabilities while preserving core protocol behavior
* **Composable** - Extensions are modular and designed to work together without conflicts, allowing implementations to adopt multiple extensions simultaneously
* **Versioned independently** - Extensions follow the core MCP versioning cycle but may adopt independent versioning as needed

A list of supported extensions can be found in the [MCP Authorization Extensions](https://github.com/modelcontextprotocol/ext-auth) repository.