# Authorization Security Considerations
Source: https://modelcontextprotocol.io/specification/2026-07-28/basic/authorization/security-considerations

This document outlines security requirements that implementers **MUST** consider when
building MCP clients and servers.

Additionally, implementors **MUST** follow OAuth 2.1 security best practices as outlined in
[OAuth 2.1 Section 7. "Security Considerations"](https://datatracker.ietf.org/doc/html/draft-ietf-oauth-v2-1-13#name-security-considerations).

## Token Audience Binding and Validation

[RFC 8707](https://www.rfc-editor.org/rfc/rfc8707.html) Resource Indicators provide critical security benefits by binding tokens to their intended
audiences **when the Authorization Server supports the capability**. To enable current and future adoption:

* MCP clients **MUST** include the `resource` parameter in authorization and token requests as specified in the [Resource Parameter Implementation](/specification/2026-07-28/basic/authorization#resource-parameter-implementation) section
* MCP servers **MUST** validate that tokens presented to them were specifically issued for their use

The [Security Best Practices document](/docs/2026-07-28/tutorials/security/security_best_practices#token-passthrough)
outlines why token audience validation is crucial and why token passthrough is explicitly forbidden.

## Token Theft

Attackers who obtain tokens stored by the client, or tokens cached or logged on the server can access protected resources with
requests that appear legitimate to resource servers.

Clients and servers **MUST** implement secure token storage and follow OAuth best practices,
as outlined in [OAuth 2.1, Section 7.1](https://datatracker.ietf.org/doc/html/draft-ietf-oauth-v2-1-13#section-7.1).

Authorization servers **SHOULD** issue short-lived access tokens to reduce the impact of leaked tokens.
For public clients, authorization servers **MUST** rotate refresh tokens as described in [OAuth 2.1 Section 4.3.1 "Token Endpoint Extension"](https://datatracker.ietf.org/doc/html/draft-ietf-oauth-v2-1-13#section-4.3.1).

## Communication Security

Implementations **MUST** follow [OAuth 2.1 Section 1.5 "Communication Security"](https://datatracker.ietf.org/doc/html/draft-ietf-oauth-v2-1-13#section-1.5).

Specifically:

1. All authorization server endpoints **MUST** be served over HTTPS.
2. All redirect URIs **MUST** be either `localhost` or use HTTPS.

## Authorization Code Protection

An attacker who has gained access to an authorization code contained in an authorization response can try to redeem the authorization code for an access token or otherwise make use of the authorization code.
(Further described in [OAuth 2.1 Section 7.5](https://datatracker.ietf.org/doc/html/draft-ietf-oauth-v2-1-13#section-7.5))

To mitigate this, MCP clients **MUST** implement PKCE according to [OAuth 2.1 Section 7.5.2](https://datatracker.ietf.org/doc/html/draft-ietf-oauth-v2-1-13#section-7.5.2) and **MUST** verify PKCE support before proceeding with authorization.
PKCE helps prevent authorization code interception and injection attacks by requiring clients to create a secret verifier-challenge pair, ensuring that only the original requestor can exchange an authorization code for tokens.

MCP clients **MUST** use the `S256` code challenge method when technically capable, as required by [OAuth 2.1 Section 4.1.1](https://datatracker.ietf.org/doc/html/draft-ietf-oauth-v2-1-13#section-4.1.1).

Since OAuth 2.1 and PKCE specifications do not define a mechanism for clients to discover PKCE support, MCP clients **MUST** rely on authorization server metadata to verify this capability:

* **OAuth 2.0 Authorization Server Metadata**: If `code_challenge_methods_supported` is absent, the authorization server does not support PKCE and MCP clients **MUST** refuse to proceed.

* **OpenID Connect Discovery 1.0**: While the [OpenID Provider Metadata](https://openid.net/specs/openid-connect-discovery-1_0.html#ProviderMetadata) does not define `code_challenge_methods_supported`, this field is commonly included by OpenID providers. MCP clients **MUST** verify the presence of `code_challenge_methods_supported` in the provider metadata response. If the field is absent, MCP clients **MUST** refuse to proceed.

Authorization servers providing OpenID Connect Discovery 1.0 **MUST** include `code_challenge_methods_supported` in their metadata to ensure MCP compatibility.

## Mix-Up Attacks

An attacker that controls one of the authorization servers an MCP client interacts with may attempt to have the client send it an authorization code or token issued by a different, honest authorization server (a mix-up attack, described in [RFC9207 Section 1](https://datatracker.ietf.org/doc/html/rfc9207#section-1)). [Authorization Response Validation](/specification/2026-07-28/basic/authorization#authorization-response-validation) specifies the required mitigation.

## Open Redirection

An attacker may craft malicious redirect URIs to direct users to phishing sites.

MCP clients **MUST** have redirect URIs registered with the authorization server.

Authorization servers **MUST** validate exact redirect URIs against pre-registered values to prevent redirection attacks.

MCP clients **SHOULD** use and verify state parameters in the authorization code flow
and discard any results that do not include or have a mismatch with the original state.

Authorization servers **MUST** take precautions to prevent redirecting user agents to untrusted URI's, following suggestions laid out in [OAuth 2.1 Section 7.12.2](https://datatracker.ietf.org/doc/html/draft-ietf-oauth-v2-1-13#section-7.12.2)

Authorization servers **SHOULD** only automatically redirect the user agent if it trusts the redirection URI. If the URI is not trusted, the authorization server MAY inform the user and rely on the user to make the correct decision.

## Client ID Metadata Document Security

When implementing [Client ID Metadata Documents](/specification/2026-07-28/basic/authorization/client-registration#client-id-metadata-documents), authorization servers **MUST** consider the security implications
detailed in [OAuth Client ID Metadata Document, Section 6](https://datatracker.ietf.org/doc/html/draft-ietf-oauth-client-id-metadata-document-00#name-security-considerations).
Key considerations include:

### Authorization Server Abuse Protection

Authorization servers fetching metadata documents **SHOULD** consider
[Server-Side Request Forgery (SSRF)](https://developer.mozilla.org/docs/Web/Security/Attacks/SSRF) risks, as described in [OAuth Client ID Metadata Document: Server Side Request Forgery (SSRF) Attacks](https://datatracker.ietf.org/doc/html/draft-ietf-oauth-client-id-metadata-document-00#name-server-side-request-forgery).

### Localhost Redirect URI Risks

Client ID Metadata Documents cannot prevent `localhost` URL impersonation by themselves.

Authorization servers:

* **SHOULD** display additional warnings for `localhost`-only redirect URIs
* **MAY** require additional attestation mechanisms for enhanced security
* **MUST** clearly display the redirect URI hostname during authorization

### Trust Policies

Authorization servers **MAY** implement domain-based trust policies for accepting Client ID Metadata Documents, as described in [Section 6.4](https://www.ietf.org/archive/id/draft-ietf-oauth-client-id-metadata-document-00.html#section-6.4) and [Section 6.8](https://www.ietf.org/archive/id/draft-ietf-oauth-client-id-metadata-document-00.html#section-6.8) of the Client ID Metadata Document specification.

## Confused Deputy Problem

Attackers can exploit MCP servers acting as intermediaries to third-party APIs, leading to [confused deputy vulnerabilities](/docs/2026-07-28/tutorials/security/security_best_practices#confused-deputy-problem).
By using stolen authorization codes, they can obtain access tokens without user consent.

MCP proxy servers using static client IDs **MUST** obtain user consent for each
[dynamically registered client](/specification/2026-07-28/basic/authorization/client-registration#dynamic-client-registration)
before forwarding to third-party authorization servers (which may require additional consent).

## Access Token Privilege Restriction

An attacker can gain unauthorized access or otherwise compromise an MCP server if the server accepts tokens issued for other resources.

MCP servers **MUST** validate access tokens before processing the request, ensuring the access token is issued specifically for the MCP server, and take all necessary steps to ensure no data is returned to unauthorized parties.

A MCP server **MUST** follow the guidelines in [OAuth 2.1 - Section 5.2](https://www.ietf.org/archive/id/draft-ietf-oauth-v2-1-13.html#section-5.2) to validate inbound tokens.

MCP servers **MUST** only accept tokens specifically intended for themselves and **MUST** reject tokens that do not include them in the audience claim or otherwise verify that they are the intended recipient of the token. See the [Security Best Practices Token Passthrough section](/docs/2026-07-28/tutorials/security/security_best_practices#token-passthrough) for details.

If the MCP server makes requests to upstream APIs, it may act as an OAuth client to them. The access token used at the upstream API is a separate token, issued by the upstream authorization server. The MCP server **MUST NOT** pass through the token it received from the MCP client.

MCP clients **MUST** implement and use the `resource` parameter as defined in [RFC 8707 - Resource Indicators for OAuth 2.0](https://www.rfc-editor.org/rfc/rfc8707.html)
to explicitly specify the target resource for which the token is being requested. This requirement aligns with the recommendation in
[RFC 9728 Section 7.4](https://datatracker.ietf.org/doc/html/rfc9728#section-7.4). This ensures that access tokens are bound to their intended resources and
cannot be misused across different services.